# lua-lsp

Lua language server for Claude Code, providing code intelligence and diagnostics.

## Supported Extensions
`.lua`

## Installation

### Via Homebrew (macOS)
```bash
brew install lua-language-server
```

### Via package manager (Linux)
```bash
# Ubuntu/Debian (via snap)
sudo snap install lua-language-server --classic

# Arch Linux
sudo pacman -S lua-language-server

# Fedora
sudo dnf install lua-language-server
```

### Manual Installation
Download pre-built binaries from the [releases page](https://github.com/LuaLS/lua-language-server/releases).

## More Information
- [Lua Language Server GitHub](https://github.com/LuaLS/lua-language-server)
- [Documentation](https://luals.github.io/)
